# ⚠️ This is a Mirror Repository

This repository is an automated mirror of the `base-action` directory from [anthropics/claude-code-action](https://github.com/anthropics/claude-code-action).

**Do not submit PRs or issues to this repository.** Instead, please contribute to the main repository:

- 🐛 [Report issues](https://github.com/anthropics/claude-code-action/issues)
- 🔧 [Submit pull requests](https://github.com/anthropics/claude-code-action/pulls)
- 📖 [View documentation](https://github.com/anthropics/claude-code-action#readme)

---
