# Claude Code Base Action

This GitHub Action allows you to run [Claude Code](https://www.anthropic.com/claude-code) within your GitHub Actions workflows. You can use this to build any custom workflow on top of Claude Code.

For simply tagging @claude in issues and PRs out of the box, [check out the Claude Code action and GitHub app](https://github.com/anthropics/claude-code-action).

## Trust model

This action is a thin wrapper that installs and runs Claude Code with the inputs you provide. It does **not** enforce any trust boundaries on its own. Running this action in a directory is equivalent to running Claude Code in that directory — Claude reads project-level configuration (`.claude/`, `CLAUDE.md`, `.mcp.json`, etc.) from the working directory, and the action's own setup steps run from there as well.

**The caller is responsible for ensuring the working directory and prompt are trusted.** If your workflow processes untrusted input (issues, fork pull requests, external comments), use [`anthropics/claude-code-action`](https://github.com/anthropics/claude-code-action) instead — it provides actor permission checks, restores project configuration from the base ref in PR contexts, and is the supported path for those scenarios.

See [Claude Code's security documentation](https://docs.anthropic.com/en/docs/claude-code/security) and the [GitHub Actions guidance on `pull_request_target`](https://securitylab.github.com/research/github-actions-preventing-pwn-requests/) for background.

## Usage

Add the following to your workflow file:

```yaml
# Using a direct prompt
- name: Run Claude Code with direct prompt
  uses: anthropics/claude-code-base-action@beta
  with:
    prompt: "Your prompt here"
    claude_args: '--allowedTools "Bash(git:*),Read,Glob,Grep"'
    anthropic_api_key: ${{ secrets.ANTHROPIC_API_KEY }}

# Or using a prompt from a file
- name: Run Claude Code with prompt file
  uses: anthropics/claude-code-base-action@beta
  with:
    prompt_file: "/path/to/prompt.txt"
    claude_args: '--allowedTools "Bash(git:*),Read,Glob,Grep"'
    anthropic_api_key: ${{ secrets.ANTHROPIC_API_KEY }}

# Or limiting the conversation turns
- name: Run Claude Code with limited turns
  uses: anthropics/claude-code-base-action@beta
  with:
    prompt: "Your prompt here"
    claude_args: |
      --allowedTools "Bash(git:*),Read,Glob,Grep"
      --max-turns 5
    anthropic_api_key: ${{ secrets.ANTHROPIC_API_KEY }}

# Using custom system prompts
- name: Run Claude Code with custom system prompt
  uses: anthropics/claude-code-base-action@beta
  with:
    prompt: "Build a REST API"
    claude_args: |
      --system-prompt "You are a senior backend engineer. Focus on security, performance, and maintainability."
      --allowedTools "Bash(git:*),Read,Glob,Grep"
    anthropic_api_key: ${{ secrets.ANTHROPIC_API_KEY }}

# Or appending to the default system prompt
- name: Run Claude Code with appended system prompt
  uses: anthropics/claude-code-base-action@beta
  with:
    prompt: "Create a database schema"
    claude_args: |
      --append-system-prompt "After writing code, be sure to code review yourself."
      --allowedTools "Bash(git:*),Read,Glob,Grep"
    anthropic_api_key: ${{ secrets.ANTHROPIC_API_KEY }}

# Using custom environment variables
- name: Run Claude Code with custom environment variables
  uses: anthropics/claude-code-base-action@beta
  with:
    prompt: "Deploy to staging environment"
    settings: |
      {
        "env": {
          "ENVIRONMENT": "staging",
          "API_URL": "https://api-staging.example.com",
          "DEBUG": "true"
        }
      }
    claude_args: '--allowedTools "Bash(git:*),Read,Glob,Grep"'
    anthropic_api_key: ${{ secrets.ANTHROPIC_API_KEY }}

# Using fallback model for handling API errors
- name: Run Claude Code with fallback model
  uses: anthropics/claude-code-base-action@beta
  with:
    prompt: "Review and fix TypeScript errors"
    claude_args: |
      --model "claude-opus-4-1-20250805"
      --fallback-model "claude-sonnet-4-20250514"
      --allowedTools "Bash(git:*),Read,Glob,Grep"
    anthropic_api_key: ${{ secrets.ANTHROPIC_API_KEY }}

# Using OAuth token instead of API key
- name: Run Claude Code with OAuth token
  uses: anthropics/claude-code-base-action@beta
  with:
    prompt: "Update dependencies"
    claude_args: '--allowedTools "Bash(git:*),Read,Glob,Grep"'
    claude_code_oauth_token: ${{ secrets.CLAUDE_CODE_OAUTH_TOKEN }}
```

### Workload Identity Federation

Instead of a static API key or OAuth token, you can authenticate via [Workload Identity Federation](https://platform.claude.com/docs/en/manage-claude/workload-identity-federation): the action fetches the workflow's GitHub OIDC token and the Claude Code CLI exchanges it for a short-lived access token. Requires the `id-token: write` permission on the job:

```yaml
permissions:
  contents: read
  id-token: write

steps:
  - name: Run Claude Code with workload identity federation
    uses: anthropics/claude-code-base-action@beta
    with:
      prompt: "Your prompt here"
      anthropic_federation_rule_id: fdrl_xxxxxxxxxxxx
      anthropic_organization_id: 00000000-0000-0000-0000-000000000000
      anthropic_service_account_id: svac_xxxxxxxxxxxx
```

Do not set `anthropic_api_key` or `claude_code_oauth_token` alongside the federation inputs — a static credential takes precedence and federation will not be used.

## Inputs

| Input                            | Description                                                                                                             | Required | Default       |
| -------------------------------- | ----------------------------------------------------------------------------------------------------------------------- | -------- | ------------- |
| `prompt`                         | The prompt to send to Claude Code                                                                                       | No\*     | `''`          |
| `prompt_file`                    | Path to a file containing the prompt to send to Claude Code                                                             | No\*     | `''`          |
| `settings`                       | Claude Code settings as a JSON string or path to a settings JSON file                                                   | No       | `''`          |
| `claude_args`                    | Additional arguments to pass directly to the Claude CLI                                                                 | No       | `''`          |
| `anthropic_api_key`              | Anthropic API key for direct Anthropic API authentication                                                               | No       | `''`          |
| `claude_code_oauth_token`        | Claude Code OAuth token as an alternative to an Anthropic API key                                                       | No       | `''`          |
| `anthropic_federation_rule_id`   | Workload identity federation rule ID (fdrl\_...). Requires `id-token: write` permission                                 | No       | `''`          |
| `anthropic_organization_id`      | Anthropic organization UUID used for workload identity federation                                                       | No       | `''`          |
| `anthropic_service_account_id`   | Service account ID (svac\_...) the federated token acts as                                                              | No       | `''`          |
| `anthropic_workspace_id`         | Workspace ID (wrkspc\_...) for federation                                                                               | No       | `''`          |
| `anthropic_oidc_audience`        | Audience for the GitHub OIDC token request                                                                              | No       | `''`          |
| `use_bedrock`                    | Use Amazon Bedrock with OIDC authentication                                                                             | No       | `'false'`     |
| `use_vertex`                     | Use Google Vertex AI with OIDC authentication                                                                           | No       | `'false'`     |
| `use_foundry`                    | Use Microsoft Foundry with OIDC authentication                                                                          | No       | `'false'`     |
| `use_node_cache`                 | Enable Node.js dependency caching for projects with lock files                                                          | No       | `'false'`     |
| `path_to_claude_code_executable` | Path to a custom Claude Code executable. A name without a slash is looked up on `PATH` only                             | No       | `''`          |
| `path_to_bun_executable`         | Path to a custom Bun executable                                                                                         | No       | `''`          |
| `show_full_output`               | Show full JSON output (⚠️ May expose secrets - see [security docs](../docs/security.md#️-full-output-security-warning)) | No       | `'false'`\*\* |
| `plugins`                        | Newline-separated Claude Code plugin names to install                                                                   | No       | `''`          |
| `plugin_marketplaces`            | Newline-separated plugin marketplace Git URLs to install                                                                | No       | `''`          |

\*Either `prompt` or `prompt_file` must be provided, but not both.

\*\*`show_full_output` is automatically enabled when GitHub Actions debug mode is active. See [security documentation](../docs/security.md#️-full-output-security-warning) for important security considerations.

## Outputs

| Output              | Description                                                                                       |
| ------------------- | ------------------------------------------------------------------------------------------------- |
| `conclusion`        | Execution status of Claude Code ('success' or 'failure')                                          |
| `execution_file`    | Path to the JSON file containing Claude Code execution log                                        |
| `structured_output` | JSON string containing structured output fields when `--json-schema` is provided in `claude_args` |
| `session_id`        | The Claude Code session ID that can be used with `--resume` to continue this conversation         |

## Environment Variables

The following environment variables can be used to configure the action:

| Variable       | Description                                           | Default |
| -------------- | ----------------------------------------------------- | ------- |
| `NODE_VERSION` | Node.js version to use (e.g., '18.x', '20.x', '22.x') | '18.x'  |

Example usage:

```yaml
- name: Run Claude Code with Node.js 20
  uses: anthropics/claude-code-base-action@beta
  env:
    NODE_VERSION: "20.x"
  with:
    prompt: "Your prompt here"
    anthropic_api_key: ${{ secrets.ANTHROPIC_API_KEY }}
```

## Custom Environment Variables

You can pass custom environment variables to Claude Code through the `env` object in `settings`:

```yaml
- name: Deploy with custom environment
  uses: anthropics/claude-code-base-action@beta
  with:
    prompt: "Deploy the application to the staging environment"
    settings: |
      {
        "env": {
          "ENVIRONMENT": "staging",
          "API_BASE_URL": "https://api-staging.example.com",
          "DATABASE_URL": "${{ secrets.STAGING_DB_URL }}",
          "DEBUG": "true",
          "LOG_LEVEL": "debug"
        }
      }
    claude_args: '--allowedTools "Bash(git:*),Read,Glob,Grep"'
    anthropic_api_key: ${{ secrets.ANTHROPIC_API_KEY }}
```

The `settings` input accepts either inline JSON or a path to a settings JSON file. Values in the `env` object are available during the Claude Code session and can reference GitHub secrets.

## Using Settings Configuration

You can provide Claude Code settings configuration in two ways:

### Option 1: Settings Configuration File

Provide a path to a JSON file containing Claude Code settings:

```yaml
- name: Run Claude Code with settings file
  uses: anthropics/claude-code-base-action@beta
  with:
    prompt: "Your prompt here"
    settings: "path/to/settings.json"
    claude_args: '--allowedTools "Bash(git:*),Read,Glob,Grep"'
    anthropic_api_key: ${{ secrets.ANTHROPIC_API_KEY }}
```

### Option 2: Inline Settings Configuration

Provide the settings configuration directly as a JSON string:

```yaml
- name: Run Claude Code with inline settings
  uses: anthropics/claude-code-base-action@beta
  with:
    prompt: "Your prompt here"
    settings: |
      {
        "model": "claude-opus-4-1-20250805",
        "env": {
          "DEBUG": "true",
          "API_URL": "https://api.example.com"
        },
        "permissions": {
          "allow": ["Bash", "Read"],
          "deny": ["WebFetch"]
        },
        "hooks": {
          "PreToolUse": [{
            "matcher": "Bash",
            "hooks": [{
              "type": "command",
              "command": "echo Running bash command..."
            }]
          }]
        }
      }
    claude_args: '--allowedTools "Bash(git:*),Read,Glob,Grep"'
    anthropic_api_key: ${{ secrets.ANTHROPIC_API_KEY }}
```

The settings file supports all Claude Code settings options including:

- `model`: Override the default model
- `env`: Environment variables for the session
- `permissions`: Tool usage permissions
- `hooks`: Pre/post tool execution hooks
- `includeCoAuthoredBy`: Include co-authored-by in git commits
- And more...

**Note**: The `enableAllProjectMcpServers` setting is always set to `true` by this action to ensure MCP servers work correctly.

## Using MCP Config

You can provide MCP configuration in two ways:

### Option 1: MCP Configuration File

Provide a path to a JSON file containing MCP configuration:

```yaml
- name: Run Claude Code with MCP config file
  uses: anthropics/claude-code-base-action@beta
  with:
    prompt: "Your prompt here"
    claude_args: |
      --mcp-config "path/to/mcp-config.json"
      --allowedTools "Bash(git:*),Read,Glob,Grep"
    anthropic_api_key: ${{ secrets.ANTHROPIC_API_KEY }}
```

### Option 2: Inline MCP Configuration

Provide the MCP configuration directly as a JSON string:

```yaml
- name: Run Claude Code with inline MCP config
  uses: anthropics/claude-code-base-action@beta
  with:
    prompt: "Your prompt here"
    claude_args: >-
      --mcp-config '{"mcpServers":{"server-name":{"command":"node","args":["./server.js"],"env":{"API_KEY":"your-api-key"}}}}'
      --allowedTools "Bash(git:*),Read,Glob,Grep"
    anthropic_api_key: ${{ secrets.ANTHROPIC_API_KEY }}
```

The MCP config file should follow this format:

```json
{
  "mcpServers": {
    "server-name": {
      "command": "node",
      "args": ["./server.js"],
      "env": {
        "API_KEY": "your-api-key"
      }
    }
  }
}
```

You can combine MCP config with other inputs like allowed tools:

```yaml
# Using multiple inputs together
- name: Run Claude Code with MCP and custom tools
  uses: anthropics/claude-code-base-action@beta
  with:
    prompt: "Access the custom MCP server and use its tools"
    claude_args: |
      --mcp-config "mcp-config.json"
      --allowedTools "Bash(git:*),Read,mcp__server-name__custom_tool"
    anthropic_api_key: ${{ secrets.ANTHROPIC_API_KEY }}
```

## Example: PR Code Review

```yaml
name: Claude Code Review

on:
  pull_request:
    types: [opened, synchronize]

jobs:
  code-review:
    runs-on: ubuntu-latest
    steps:
      - name: Checkout code
        uses: actions/checkout@v6
        with:
          fetch-depth: 0

      - name: Run Code Review with Claude
        id: code-review
        uses: anthropics/claude-code-base-action@beta
        with:
          prompt: "Review the PR changes. Focus on code quality, potential bugs, and performance issues. Suggest improvements where appropriate. Write your review as markdown text."
          claude_args: '--allowedTools "Bash(git diff --name-only HEAD~1),Bash(git diff HEAD~1),Read,Glob,Grep,Write"'
          anthropic_api_key: ${{ secrets.ANTHROPIC_API_KEY }}

      - name: Extract and Comment PR Review
        if: steps.code-review.outputs.conclusion == 'success'
        uses: actions/github-script@v7
        with:
          github-token: ${{ secrets.GITHUB_TOKEN }}
          script: |
            const fs = require('fs');
            const executionFile = '${{ steps.code-review.outputs.execution_file }}';
            const executionLog = JSON.parse(fs.readFileSync(executionFile, 'utf8'));

            // Extract the review content from the execution log.
            // The SDK writes top-level events with `type`; assistant text is nested
            // under `message.content`.
            let review = '';

            // Prefer the final result event when it is available.
            for (let i = executionLog.length - 1; i >= 0; i--) {
              const entry = executionLog[i];
              if (entry?.type === 'result' && typeof entry.result === 'string') {
                review = entry.result;
                break;
              }
            }

            // Fallback to the last assistant text block if no result event was written.
            if (!review) {
              for (let i = executionLog.length - 1; i >= 0; i--) {
                const entry = executionLog[i];
                if (entry?.type !== 'assistant' || !Array.isArray(entry.message?.content)) {
                  continue;
                }

                review = entry.message.content
                  .filter((block) => block?.type === 'text' && typeof block.text === 'string')
                  .map((block) => block.text)
                  .join('\n');

                if (review) {
                  break;
                }
              }
            }

            if (review) {
              github.rest.issues.createComment({
                issue_number: context.issue.number,
                owner: context.repo.owner,
                repo: context.repo.repo,
                body: "## Claude Code Review\n\n" + review + "\n\n*Generated by Claude Code*"
              });
            }
```

For typed automation output, prefer passing `--json-schema` in `claude_args`
and reading `steps.<id>.outputs.structured_output` instead of parsing the full
execution log.

Check out additional examples in [`./examples`](./examples).

## Using Cloud Providers

You can authenticate with Claude using any of these methods:

1. Direct Anthropic API (default) - requires API key or OAuth token
2. Amazon Bedrock - requires OIDC authentication and automatically uses cross-region inference profiles
3. Google Vertex AI - requires OIDC authentication

**Note**:

- Bedrock and Vertex use OIDC authentication exclusively
- AWS Bedrock automatically uses cross-region inference profiles for certain models
- For cross-region inference profile models, you need to request and be granted access to the Claude models in all regions that the inference profile uses
- The Bedrock API endpoint URL is automatically constructed using the AWS_REGION environment variable (e.g., `https://bedrock-runtime.us-west-2.amazonaws.com`)
- You can override the Bedrock API endpoint URL by setting the `ANTHROPIC_BEDROCK_BASE_URL` environment variable

### Model Configuration

Use provider-specific model names based on your chosen provider:

```yaml
# For direct Anthropic API (default)
- name: Run Claude Code with Anthropic API
  uses: anthropics/claude-code-base-action@beta
  with:
    prompt: "Your prompt here"
    claude_args: "--model claude-3-7-sonnet-20250219"
    anthropic_api_key: ${{ secrets.ANTHROPIC_API_KEY }}

# For Amazon Bedrock (requires OIDC authentication)
- name: Configure AWS Credentials (OIDC)
  uses: aws-actions/configure-aws-credentials@v4
  with:
    role-to-assume: ${{ secrets.AWS_ROLE_TO_ASSUME }}
    aws-region: us-west-2

- name: Run Claude Code with Bedrock
  uses: anthropics/claude-code-base-action@beta
  with:
    prompt: "Your prompt here"
    claude_args: "--model anthropic.claude-3-7-sonnet-20250219-v1:0"
    use_bedrock: "true"

# For Google Vertex AI (requires OIDC authentication)
- name: Authenticate to Google Cloud
  uses: google-github-actions/auth@v2
  with:
    workload_identity_provider: ${{ secrets.GCP_WORKLOAD_IDENTITY_PROVIDER }}
    service_account: ${{ secrets.GCP_SERVICE_ACCOUNT }}

- name: Run Claude Code with Vertex AI
  uses: anthropics/claude-code-base-action@beta
  with:
    prompt: "Your prompt here"
    claude_args: "--model claude-3-7-sonnet@20250219"
    use_vertex: "true"
```

## Example: Using OIDC Authentication for AWS Bedrock

This example shows how to use OIDC authentication with AWS Bedrock:

```yaml
- name: Configure AWS Credentials (OIDC)
  uses: aws-actions/configure-aws-credentials@v4
  with:
    role-to-assume: ${{ secrets.AWS_ROLE_TO_ASSUME }}
    aws-region: us-west-2

- name: Run Claude Code with AWS OIDC
  uses: anthropics/claude-code-base-action@beta
  with:
    prompt: "Your prompt here"
    use_bedrock: "true"
    claude_args: |
      --model "anthropic.claude-3-7-sonnet-20250219-v1:0"
      --allowedTools "Bash(git:*),Read,Glob,Grep"
```

## Example: Using OIDC Authentication for GCP Vertex AI

This example shows how to use OIDC authentication with GCP Vertex AI:

```yaml
- name: Authenticate to Google Cloud
  uses: google-github-actions/auth@v2
  with:
    workload_identity_provider: ${{ secrets.GCP_WORKLOAD_IDENTITY_PROVIDER }}
    service_account: ${{ secrets.GCP_SERVICE_ACCOUNT }}

- name: Run Claude Code with GCP OIDC
  uses: anthropics/claude-code-base-action@beta
  with:
    prompt: "Your prompt here"
    use_vertex: "true"
    claude_args: |
      --model "claude-3-7-sonnet@20250219"
      --allowedTools "Bash(git:*),Read,Glob,Grep"
```

## Security Best Practices

**⚠️ IMPORTANT: Never commit API keys directly to your repository! Always use GitHub Actions secrets.**

To securely use your Anthropic API key:

1. Add your API key as a repository secret:

   - Go to your repository's Settings
   - Navigate to "Secrets and variables" → "Actions"
   - Click "New repository secret"
   - Name it `ANTHROPIC_API_KEY`
   - Paste your API key as the value

2. Reference the secret in your workflow:
   ```yaml
   anthropic_api_key: ${{ secrets.ANTHROPIC_API_KEY }}
   ```

**Never do this:**

```yaml
# ❌ WRONG - Exposes your API key
anthropic_api_key: "sk-ant-..."
```

**Always do this:**

```yaml
# ✅ CORRECT - Uses GitHub secrets
anthropic_api_key: ${{ secrets.ANTHROPIC_API_KEY }}
```

This applies to all sensitive values including API keys, access tokens, and credentials.
We also recommend that you always use short-lived tokens when possible

## License

This project is licensed under the MIT License—see the LICENSE file for details.
